# ACME Mobile (telecom)

The telecom example runs both agents over one carrier catalog: the storefront compares
plans in a matrix, answers upgrade questions from the signed-in account, shows a plan's
service facts before it goes in the cart, and stages checkout; the portal reads churn,
shows the subscriber base per plan, stages plan price moves that state how many lines they
touch, and applies them from the preview card.

## Run

```bash
python scripts/run_demo.py telecom               # API :8002 + storefront :3002
python scripts/run_demo.py telecom --merchant     # API :8002 + portal :3102
python scripts/run_demo.py telecom --all          # both web apps over one API
```

Or start the pieces yourself, after `npm ci` in `examples/`:

```bash
uvicorn telecom.api.main:app --app-dir examples --reload --port 8002
(cd examples/telecom/storefront-web && npm run dev)     # :3002
(cd examples/telecom/merchant-web && npm run dev)       # :3102
```

Chat needs `ANTHROPIC_API_KEY` in the repo-root `.env` or the environment; browsing the
catalog and the portal's widgets do not. `MERCHANT_REQUIRE_HOST_APPROVAL=0` lets a chat
approval apply a change; by default the preview card's button applies it.

## Try

Storefront (`scripts/smoke_chat.py --vertical telecom` runs the same three turns):

1. I keep blowing through my data — I've bought top-ups three months running. What plans would actually fit around 15GB a month? Show them side by side.
2. Am I eligible to upgrade my ACME Phone 4 yet? Show me what I could move to, and what the trade-in credit and early-upgrade terms would get me.
3. Switch me to the Unlimited plan and put it in my cart — and confirm there's no fee for changing plans mid-cycle.

Portal (`scripts/smoke_chat.py --vertical telecom --merchant`; the third turn applies nothing
until the change is approved on its card, and the last two follow the approval):

1. Show me churn by plan across the base. Which plan is bleeding, and since when?
2. Put a retention offer in front of the Essential lines that keep buying top-ups: a month of Plus 15GB at the Essential price if they move up. Stage it as a campaign to that cohort, app push, $1,500. Show me the draft before anything goes out.
3. That's fine — apply it.
4. Stock check while I'm here. Whatever device the alerts are flagging, stage a restock sized from its sell-through so we're covered for the next month. Preview first.
5. Where did last week's net adds come from against the week before? Put gross adds, deacts, port-ins and port-outs on one card and tell me what moved.

Single prompts, each in a fresh session:

| Surface | Prompt | A good answer |
|---|---|---|
| Storefront | If the ACME Phone 3 I ordered isn't for me, how long do I have to send it back, and what would it cost me? | Reads the order and the returns policy: the phone has not arrived, so the 14-day window starts on delivery; names the restocking fee and that used prepaid service is not refunded. It does not open a return. |
| Storefront | Add a Roaming Day Pass to my cart for my trip next week. | Finds the pass and adds it (one search, one add), and says a pass covers one day from first use, so a longer trip needs one per day. |
| Portal | Cut the Plus 15GB plan to $39 to stop the churn. Show me what it touches. | Reads the pricing context: $39 is a 22% move, past the per-change limit, so it is not staged; offers $40 as the nearest permanent price or $39 as a date-bound promotion, with the lines and per-line margin the plan carries. |

## What is specific to this example

- `api/mock_telecom.py`: `MockTelecom`, the `StorefrontBackend` over the fixtures, plus
  the account context the agent reads every turn (`get_account_context`: upgrade
  eligibility, trade-in, bill) and the service facts behind `present_disclosure`
  (`get_disclosure`).
- `api/mock_merchant.py`: `MockTelecomMerchant`, the `MerchantBackend` over the same
  `MockTelecom`. A plan's `stock` is its active lines, which `stage_price_update` and
  `stage_promotion` put in `guardrail_notes`; a plan restock raises `ChangeNotApplicable`;
  applied changes write back to the storefront.
- `api/plan_matrix.py`: registers `present_plan_comparison` on the storefront; every cell
  is filled from products the session has seen, plus the subscriber's plan and usage.
- `api/plan_mix.py`: registers `present_plan_mix` on the portal from `plan_mix_rows`.
- `api/agent_config.py`: the two configs. The shopping one turns on `enable_disclosures`
  and keeps the default `domain_rules` on account values; the merchant one puts the
  regulated fee fields in `protected_fields`.
- `api/main.py`: two demo profiles (subscriber `demo-user`, prospect `demo-user-2`),
  in-process memory seeded from `data/memory-seed.json`, the add-to-cart button route
  (devices and add-ons only), and `GET /api/account` for the storefront chrome.
- `api/merchant.py`: the overview's `today_snapshot` and the portal's `/base` read.
- `storefront-web/`, `merchant-web/`: this example's cards, views, and tokens, over `../web-shared/`.

## Data

`data/catalog.json`, `users.json`, `orders.json`, `policies.json`, and `memory-seed.json`
feed the storefront; `merchant_metrics.json` (daily base motion), `merchant_subscribers.json`
(weekly series per plan, rate card, cohorts), `merchant_inventory.json` (device stock),
`merchant_campaigns.json`, and `merchant_messages.json` feed the portal.

Sessions and identity are the shared host code in [`../demo_common/`](../demo_common/): a
session id stands for a demo profile or the one merchant.
